# Hosting the research agent

This directory deploys the research agent from
[`00_The_one_liner_research_agent.ipynb`](../00_The_one_liner_research_agent.ipynb)
through three tiers: local Docker, Modal, and Kubernetes. The agent, the
container image, and the HTTP interface are the **same** across all three —
only the operational machinery around the container changes.

Walk through [`07_Hosting_the_agent.ipynb`](../07_Hosting_the_agent.ipynb) for
the full narrative.

## Interface contract

All three tiers conform to this contract. The Kubernetes gateway routes against it.

```
The agent image exposes:

  GET  /health
       → 200 {"status": "ok"}
       Liveness check for orchestration.

  POST /sessions/{session_id}/messages
       Body: {"prompt": "<user message>"}
       → 200 text/event-stream
         event: message  — data is a serialized SDK message
                           (SystemMessage | AssistantMessage | ResultMessage)
         event: done     — turn complete
         event: error    — data is {"message": "..."}
       Resumes the session if it exists, creates if not.
       Stream contains ONLY the new turn's events, not history.

  session_id MUST match ^[A-Za-z0-9][A-Za-z0-9_-]{0,63}$. Invalid → 400.

  Port: 8000
  Required env: ANTHROPIC_API_KEY
  Optional env: MODEL (default: claude-sonnet-5-5),
                CLAUDE_CONFIG_DIR (default: /data — mount this for persistence),
                AGENT_AUTH_TOKEN (when set, /sessions/* requires
                                  Authorization: Bearer <token>; /health stays open)

  ⚠️  SECURITY: This server has no authentication by default. It MUST sit
      behind a gateway/proxy that (1) authenticates callers and (2) only
      forwards session_ids that belong to the authenticated caller. Do not
      expose port 8000 to the internet directly.

      If there is no gateway (tier 2: Modal hands out a public tunnel), set
      AGENT_AUTH_TOKEN. It is the minimal stand-in, not a replacement — it
      does not scope session_ids to callers.

  LIFECYCLE: The server does not self-terminate. The orchestrator is
      responsible for killing idle containers.
```

## Directory layout

```
hosting/
  README.md            ← you are here
  Dockerfile           ← shared agent image (build context = claude_agent_sdk/)
  Dockerfile.dockerignore
  server.py            ← FastAPI + SSE server (the hybrid path)
  run_once.py          ← ephemeral path: one prompt, print result, exit
  entrypoint.sh        ← dispatches: ephemeral run vs. start server
  requirements.txt
  .env.example         ← ANTHROPIC_API_KEY, MODEL
  docker/              ← Tier 1: local Docker / docker-compose
  modal/               ← Tier 2: Modal Sandbox
  kubernetes/          ← Tier 3: pod-per-session on your own k8s cluster
```

## Build

The Docker build context is the **parent** directory (`claude_agent_sdk/`), not
`hosting/`, because the image needs `research_agent/` and `utils/` alongside
`hosting/`:

```bash
cd claude_agent_sdk/
docker build -f hosting/Dockerfile -t research-agent .
```

> The build uses the sibling `Dockerfile.dockerignore` (note the prefixed name),
> which requires BuildKit — the default builder in Docker 23.0+ and Docker
> Desktop. On an older engine, run the build with `DOCKER_BUILDKIT=1`.
